---
title: Claude Mythos 5.2
url: https://platform.claude.com/docs/en/models/mythos-5-2/overview
description: Claude Mythos 5.2 is the same model as Claude Fable 5.2, available only to organizations verified through Anthropic's verification programs. Model IDs, specifications, pricing, and how to request access.
---

**Verification required.** Released November 9, 2026.

Claude Fable 5.2 for verified organizations

Model ID: `claude-mythos-5-2`

Context window: 1M tokens · Max output: 128K tokens · Input pricing: $8 / MTok · Output pricing: $40 / MTok

[Announcement](https://www.anthropic.com/claude-fable-and-mythos-5-2) · [What’s new](https://platform.claude.com/docs/en/models/fable-5-2/whats-new-fable-5-2) · [Migration guide](https://platform.claude.com/docs/en/models/fable-5-2/migration-guide#migrating-from-claude-mythos-5-1-to-claude-mythos-5-2)

Claude Mythos 5.2 is available only to organizations verified through Anthropic’s verification programs, such as the [Cyber Verification Program](https://support.claude.com/articles/14604842). It has the same specifications and pricing as Claude Fable 5.2. To request access, apply to the program that covers your use case. [See Claude Fable 5.2](https://platform.claude.com/docs/en/models/fable-5-2/overview) · [How refusals and fallback work](https://platform.claude.com/docs/en/build-with-claude/refusals-and-fallback)

## How it compares

| Model | Context | Max output | Price / MTok | Latency | Thinking | Default effort | Knowledge cutoff |
| :---- | :---- | :---- | :---- | :---- | :---- | :---- | :---- |
| [Claude Fable 5.2](https://platform.claude.com/docs/en/models/fable-5-2/overview) | 1M | 128K | $8 / $40 | Moderate | Adaptive (always on) | `high` | Jun 2026 |
| **Claude Mythos 5.2** (this model) | 1M | 128K | $8 / $40 | Moderate | Adaptive (always on) | `high` | Jun 2026 |
| [Claude Opus 5.6](https://platform.claude.com/docs/en/models/opus-5-6/overview) | 1M | 128K | $4 / $20 | Moderate | Adaptive (always on) | `medium` | Oct 2026 |
| [Claude Sonnet 5.6](https://platform.claude.com/docs/en/models/sonnet-5-6/overview) | 1M | 128K | $2 / $10 | Fast | Adaptive (always on) | `medium` | Oct 2026 |
| [Claude Haiku 5.5](https://platform.claude.com/docs/en/models/haiku-5-5/overview) | 1M | 128K | From $0.10 / $0.50 | Fastest | Adaptive | `medium` | Jun 2026 |

* **Context:** 1M tokens is roughly 555k words or 2.5M Unicode characters on the current tokenizer (introduced with Claude Opus 4.7); models before it fit about 750k words in 1M tokens. 200k tokens is roughly 150k words.
* **Max output:** Synchronous Messages API limit. On the Message Batches API, Claude Opus 5.5, Claude Opus 5, Claude Sonnet 5.5, Claude Sonnet 5, Claude Haiku 5.5, Claude Opus 4.8, Claude Opus 4.7, Claude Opus 4.6, and Claude Sonnet 4.6 support up to 300k output tokens with the output-300k-2026-03-24 beta header.
* **Price / MTok:** Input / output, base price per million tokens. Batch API requests are 50% off; prompt caching reads cost 10% of the base input price (2.5% on Claude Fable 5.2, Claude Mythos 5.2, Claude Fable 5.1, and Claude Mythos 5.1, 5% on Claude Opus 5.6, Claude Opus 5.5, Claude Sonnet 5.6, and Claude Sonnet 5.5). See Pricing for the full list.
* **Latency:** Comparative latency, relative to the current lineup, as published in the models overview. Actual latency depends on prompt length, output length, and thinking effort.
* **Thinking:** Adaptive thinking lets the model decide how much to think, steered by effort. Extended thinking is the manual budget\_tokens mode on earlier models.
* **Default effort:** The effort parameter’s default on the Claude API. Models without a value don’t support the parameter.
* **Knowledge cutoff:** Reliable knowledge cutoff: the date through which the model’s knowledge is most extensive and reliable.

## Specifications

### Model IDs

| Platform | Model ID |
| :---- | :---- |
| Claude API | `claude-mythos-5-2` |
| [Amazon Bedrock (bedrock-runtime)](https://platform.claude.com/docs/en/build-with-claude/claude-on-amazon-bedrock-legacy) | `global.anthropic.claude-mythos-5-2` |
| [Claude Models on Google Cloud (Google managed)](https://platform.claude.com/docs/en/build-with-claude/claude-models-on-google-cloud/google-managed) | `claude-mythos-5-2` |
| [Microsoft Foundry](https://platform.claude.com/docs/en/build-with-claude/claude-in-microsoft-foundry) | `claude-mythos-5-2` |
| [Claude Models on Google Cloud (Anthropic managed)](https://platform.claude.com/docs/en/build-with-claude/claude-models-on-google-cloud/anthropic-managed) | `claude-mythos-5-2` |

### Pricing

| Feature | Value |
| :---- | :---- |
| Input | $8 / MTok |
| Output | $40 / MTok |
| [5m cache write](https://platform.claude.com/docs/en/build-with-claude/prompt-caching) | $10 / MTok |
| [1h cache write](https://platform.claude.com/docs/en/build-with-claude/prompt-caching) | $16 / MTok |
| [Cache read](https://platform.claude.com/docs/en/build-with-claude/prompt-caching) | $0.20 / MTok |
| [Batch API](https://platform.claude.com/docs/en/build-with-claude/batch-processing) | 50% discount on input and output |

[Full price list](https://platform.claude.com/docs/en/about-claude/pricing)

### Capabilities

| Feature | Value |
| :---- | :---- |
| [Context window](https://platform.claude.com/docs/en/build-with-claude/context-windows) | 1M tokens |
| Max output | 128K tokens |
| [Thinking](https://platform.claude.com/docs/en/build-with-claude/thinking) | Adaptive (always on) |
| [Default effort](https://platform.claude.com/docs/en/build-with-claude/effort) | `high` |
| Comparative latency | Moderate |
| Input → output | Text and images → text |
| Reliable knowledge cutoff | Jun 2026 |
| Training data cutoff | Jun 2026 |

### Availability

| Feature | Value |
| :---- | :---- |
| [Status](https://platform.claude.com/docs/en/about-claude/model-deprecations) | Active (verification required) |
| Released | November 9, 2026 |
| Retirement | Not sooner than November 9, 2027 |
| Platforms | Claude API, [Amazon Bedrock (bedrock-runtime)](https://platform.claude.com/docs/en/build-with-claude/claude-on-amazon-bedrock-legacy), [Claude Models on Google Cloud (Google managed)](https://platform.claude.com/docs/en/build-with-claude/claude-models-on-google-cloud/google-managed), [Microsoft Foundry](https://platform.claude.com/docs/en/build-with-claude/claude-in-microsoft-foundry), [Claude Models on Google Cloud (Anthropic managed)](https://platform.claude.com/docs/en/build-with-claude/claude-models-on-google-cloud/anthropic-managed) |

## Reference

<CardGroup cols={3}>
  <Card title="Migrating from Claude Mythos 5.1" icon="arrow-right" href="https://platform.claude.com/docs/en/models/fable-5-2/migration-guide#migrating-from-claude-mythos-5-1-to-claude-mythos-5-2">
    What changes when you move from Claude Mythos 5.1.
  </Card>

  <Card title="System card" icon="file" href="https://www.anthropic.com/document/claude-fable-5-2-mythos-5-2-system-card">
    Safety evaluations and deployment decisions for Claude Fable 5.2 and Claude Mythos 5.2.
  </Card>

  <Card title="Pricing" icon="coins" href="https://platform.claude.com/docs/en/about-claude/pricing">
    Full price list, including batch discounts and prompt caching rates.
  </Card>

  <Card title="Model IDs and versioning" icon="fingerprint" href="https://platform.claude.com/docs/en/about-claude/models/model-ids-and-versions">
    How model IDs, aliases, and pinned snapshots work.
  </Card>

  <Card title="Model deprecations" icon="clock" href="https://platform.claude.com/docs/en/about-claude/model-deprecations">
    Lifecycle status and retirement commitments for every Claude model.
  </Card>

  <Card title="Fast mode" icon="lightning" href="https://platform.claude.com/docs/en/build-with-claude/fast-mode">
    Faster output from Claude Mythos 5.2 in Messages API requests, at premium pricing.
  </Card>
</CardGroup>
